# Debugging
Source: https://modelcontextprotocol.io/docs/2026-07-28/tools/debugging

A comprehensive guide to debugging Model Context Protocol (MCP) integrations

Effective debugging is essential when developing MCP servers or integrating
them with applications. This guide covers the debugging tools and approaches
available in the MCP ecosystem.

## Debugging tools overview

MCP provides several tools for debugging at different levels:

1. **[MCP Inspector](/docs/2026-07-28/tools/inspector)**: interactive, transport-agnostic
   testing UI. Connect to stdio or Streamable HTTP servers, invoke
   [tools](/specification/2026-07-28/server/tools),
   [prompts](/specification/2026-07-28/server/prompts), and
   [resources](/specification/2026-07-28/server/resources), and watch the
   notification stream. This should be your first stop.
2. **Server logging**: structured logs to stderr (stdio transport) or via
   [OpenTelemetry](https://opentelemetry.io/) (all transports).
   Logging over the protocol (`notifications/message`) is
   [deprecated](/specification/2026-07-28/deprecated) as of protocol version `2026-07-28`.
3. **Client developer tools**: most MCP clients expose logs and connection
   state. See [Debugging in Claude Desktop](#debugging-in-claude-desktop)
   below for one example, or consult your client's documentation.

## Implementing logging

### Server-side logging

When building a server that uses the local
[stdio transport](/specification/2026-07-28/basic/transports/stdio), all messages
logged to stderr (standard error) will be captured by the host application
automatically.

> [!WARNING]
>
> Local MCP servers should not log messages to stdout (standard out), as this
> will interfere with protocol operation.

For servers using the
[Streamable HTTP transport](/specification/2026-07-28/basic/transports/streamable-http),
stderr is not captured by the client. Use your own server-side log aggregation
or [OpenTelemetry](https://opentelemetry.io/) for logs, and standard HTTP
tooling (curl, browser DevTools Network panel) to inspect requests and SSE
streams.

For all [transports](/specification/2026-07-28/basic/transports), record what the
server is doing as it runs. For example, to write to stderr:

```python Python theme={null}
import logging

from mcp.server import MCPServer

logger = logging.getLogger(__name__)

mcp = MCPServer("reports")


@mcp.tool()
async def fetch_report(report_id: str) -> str:
    """Fetch a report by id."""
    logger.info("Fetching report %s", report_id)
    return f"Report {report_id} is ready."
```

```typescript TypeScript theme={null}
import { McpServer } from "@modelcontextprotocol/server";
import { z } from "zod";

const server = new McpServer({ name: "reports", version: "1.0.0" });

server.registerTool(
  "fetch_report",
  {
    description: "Fetch a report by id.",
    inputSchema: z.object({ reportId: z.string() }),
  },
  async ({ reportId }) => {
    console.error(`Fetching report ${reportId}`);
    return {
      content: [{ type: "text", text: `Report ${reportId} is ready.` }],
    };
  },
);
```

Important events to log:

* Startup steps
* Resource access
* Tool execution
* Error conditions
* Performance metrics

## Common issues

The examples below use Claude Desktop's
[`claude_desktop_config.json`](/docs/2026-07-28/develop/connect-local-servers); the same
principles apply to any stdio-based MCP client.

### Working directory

When an MCP client launches a stdio server:

* The working directory for servers launched via the client's config may be
  undefined (like `/` on macOS) since the client could be started from
  anywhere
* Always use absolute paths in your configuration and `.env` files to ensure
  reliable operation
* For testing servers directly via command line, the working directory will be
  where you run the command

For example in `claude_desktop_config.json`, use:

```json theme={null}
{
  "mcpServers": {
    "filesystem": {
      "command": "npx",
      "args": [
        "-y",
        "@modelcontextprotocol/server-filesystem@2.4.1",
        "/Users/username/data"
      ]
    }
  }
}
```

Instead of relative paths like `./data`

### Environment variables

MCP servers launched over stdio inherit only a limited subset of environment
variables automatically (the exact set is platform-dependent).

To override the default variables or provide your own, you can specify an
`env` key in `claude_desktop_config.json`:

```json theme={null}
{
  "mcpServers": {
    "myserver": {
      "command": "mcp-server-myapp",
      "env": {
        "MYAPP_API_KEY": "some_key"
      }
    }
  }
}
```

### Server startup

Common startup problems:

1. **Path Issues**
   * Incorrect server executable path
   * Missing required files
   * Permission problems
   * Try using an absolute path for `command`

2. **Configuration Errors**
   * Invalid JSON syntax
   * Missing required fields
   * Type mismatches

3. **Environment Problems**
   * Missing environment variables
   * Incorrect variable values
   * Permission restrictions

### Connection problems

When servers fail to connect:

1. Check client logs
2. Verify server process is running
3. Test standalone with [Inspector](/docs/2026-07-28/tools/inspector)
4. Verify
   [protocol compatibility](/docs/2026-07-28/learn/versioning#negotiation): call
   [`server/discover`](/specification/2026-07-28/server/discover) to see which
   protocol versions the server supports. An
   `UnsupportedProtocolVersionError` (`-32022`) lists the server's supported
   versions in its `data` field
5. Check the
   [per-request `_meta` fields](/specification/2026-07-28/basic/index#_meta):
   every request must carry `io.modelcontextprotocol/protocolVersion` and
   `io.modelcontextprotocol/clientCapabilities`, and clients should also
   include `io.modelcontextprotocol/clientInfo`. A request missing either
   required field is rejected with error `-32602` (Invalid params), the same
   code returned for many other malformed inputs. If the server needs a
   capability the request's `clientCapabilities` did not declare, such as
   [elicitation](/specification/2026-07-28/client/elicitation), it returns a
   `MissingRequiredClientCapabilityError` (`-32021`) naming the missing
   capabilities. Inspect the request's `_meta` and the
   [`server/discover`](/specification/2026-07-28/server/discover) response to
   verify both sides declared what you expect

## Debugging in Claude Desktop

Claude Desktop is one of many MCP clients. It is available on
macOS, Windows, and Linux.

### Checking server status

Click the plus icon in the chat input, then find your server under
**Connectors** or **Plugins**.

### Viewing logs

Log files are written to:

* macOS: `~/Library/Logs/Claude`
* Windows: `%APPDATA%\Claude\logs`
* Linux: `~/.config/Claude/logs`

```bash macOS theme={null}
tail -n 20 -F ~/Library/Logs/Claude/mcp*.log
```

```bash Linux theme={null}
tail -n 20 -F ~/.config/Claude/logs/mcp*.log
```

```powershell Windows theme={null}
type "$env:AppData\Claude\logs\mcp*.log"
```

The logs capture:

* Server connection events
* Configuration issues
* Runtime errors
* Message exchanges

### Using Chrome DevTools

Access Chrome's developer tools inside Claude Desktop to investigate
client-side errors:

1. Create a `developer_settings.json` file with `allowDevTools` set to true:

```bash macOS theme={null}
echo '{"allowDevTools": true}' > ~/Library/Application\ Support/Claude/developer_settings.json
```

```powershell Windows theme={null}
'{"allowDevTools": true}' | Set-Content "$env:AppData\Claude\developer_settings.json"
```

2. Open DevTools: `Command-Option-I` (macOS) or `Ctrl+Alt+I` (Windows)

Note: You'll see two DevTools windows:

* Main content window
* App title bar window

Use the Console panel to inspect client-side errors.

Use the Network panel to inspect:

* Message payloads
* Connection timing

## Debugging workflow

### Development cycle

1. Initial Development
   * Use [Inspector](/docs/2026-07-28/tools/inspector) for basic testing
   * Implement core functionality
   * Add logging points

2. Integration Testing
   * Test in your target MCP client
   * Monitor logs
   * Check error handling

### Testing changes

To test changes efficiently:

* **Configuration changes**: Restart the MCP client
* **Server code changes**: Restart the client (for Claude Desktop, fully quit
  and reopen; closing the window is not enough)
* **Quick iteration**: Use [Inspector](/docs/2026-07-28/tools/inspector) during
  development

## Best practices

### Logging strategy

1. **Structured Logging**
   * Use consistent formats
   * Include context
   * Add timestamps
   * Track request IDs

2. **Error Handling**
   * Log stack traces
   * Include error context
   * Track error patterns
   * Monitor recovery

3. **Performance Tracking**
   * Log operation timing
   * Monitor resource usage
   * Track message sizes
   * Measure latency

### Security considerations

When debugging:

1. **Sensitive Data**
   * Sanitize logs
   * Protect credentials
   * Mask personal information

2. **Access Control**
   * Verify permissions
   * Check authentication
   * Monitor access patterns

For a full treatment of MCP attack vectors and mitigations, see
[Security Best Practices](/docs/2026-07-28/tutorials/security/security_best_practices).

## Getting help

When encountering issues:

1. **First Steps**
   * Check server logs
   * Test with [Inspector](/docs/2026-07-28/tools/inspector)
   * Review configuration
   * Verify environment

2. **Support Channels**
   * [GitHub issues](https://github.com/modelcontextprotocol/modelcontextprotocol/issues)
   * [GitHub discussions](https://github.com/modelcontextprotocol/modelcontextprotocol/discussions)

3. **Providing Information**
   * Log excerpts
   * Configuration files
   * Steps to reproduce
   * Environment details

## Next steps

> [card] [MCP Inspector](/docs/2026-07-28/tools/inspector)
>
> Learn to use the MCP Inspector

> [card] [Build an MCP server](/docs/2026-07-28/develop/build-server)
>
> Walk through building a server from scratch

> [card] [Connect local servers](/docs/2026-07-28/develop/connect-local-servers)
>
> Full claude_desktop_config.json reference and troubleshooting