# MCP Inspector
Source: https://modelcontextprotocol.io/docs/2026-07-28/tools/inspector

Interactive developer tooling for testing and debugging MCP servers, in the browser, on the command line, and in the terminal

The [MCP Inspector](https://github.com/modelcontextprotocol/inspector) is the reference developer tool for testing and debugging [MCP servers](/docs/2026-07-28/learn/server-concepts). It ships as a single package, `@modelcontextprotocol/inspector`, providing **three clients behind one binary**:

| Client | Invocation | What it's for |
| - | - | - |
| **Web** | `npx @modelcontextprotocol/inspector` | A full graphical inspector in the browser. The default, and the richest surface. |
| **CLI** | `npx @modelcontextprotocol/inspector --cli` | A scriptable, machine-readable client for CI, shell pipelines, and coding agents. |
| **TUI** | `npx @modelcontextprotocol/inspector --tui` | An interactive terminal UI, for when a browser isn't available or wanted. |

All three are built on the same shared core, so a connection behaves identically across them: the same transports, the same configuration files, the same OAuth state on disk, and the same [protocol-era](/docs/2026-07-28/tools/inspector/protocol-eras) negotiation (legacy vs. modern 2026-07-28).

The package also installs **`mcpdo`**, an experimental [connection client](/docs/2026-07-28/tools/inspector/mcpdo) that connects to a server once and keeps it open across many commands, on the same core.

Beyond the base protocol, the Inspector supports the official [MCP Apps](/extensions/apps/overview) (rendered in the web client), [Skills](/extensions/skills/overview), [Tasks](/extensions/tasks/overview), [Events](/extensions/events/overview), and [Enterprise-Managed Authorization](/extensions/auth/enterprise-managed-authorization) extensions. See the [Extension Support Matrix](/extensions/client-matrix) for other clients. It also reads [Server Cards](/seps/2127-mcp-server-cards) (SEP-2127) to import, compare and check HTTP servers; see [Server Cards](/docs/2026-07-28/tools/inspector/web#server-cards).

![](https://mintcdn.com/mcp/pUebPdrb6PY5_mfH/images/inspector/web-monitor-sidebar.png?fit=max\&auto=format\&n=pUebPdrb6PY5_mfH\&q=85\&s=2ced9eeefa020be53fe4fe957b7d07c6)

The MCP Inspector web client after a tool call, with the monitoring sidebar pinned and widened so the JSON-RPC exchange stays readable while you work.

## Quickstart

The Inspector requires **Node.js 22.23.4+, 24.22.1+, or 26.12.1+** and runs directly through `npx`. No installation is required:

> [tab] Web
>
> ```bash theme={null}
> # Launch the web UI and connect to a local stdio server
> npx @modelcontextprotocol/inspector node path/to/server/index.js
>
> # Or launch with no target and add servers from the UI
> npx @modelcontextprotocol/inspector
> ```
>
> The command prints a URL carrying a per-launch API token and opens it in your browser (set `MCP_AUTO_OPEN_ENABLED=false` to stop it opening). See [Web client](/docs/2026-07-28/tools/inspector/web).

> [tab] CLI
>
> ```bash theme={null}
> # List a server's tools and exit
> npx @modelcontextprotocol/inspector --cli node path/to/server/index.js --method tools/list
>
> # Call a tool and pipe the result into jq
> npx @modelcontextprotocol/inspector --cli https://api.example.com/mcp --transport http \
>   --method tools/call --tool-name get_weather --tool-arg city=Boston --format json | jq .result
> ```
>
> See [CLI client](/docs/2026-07-28/tools/inspector/cli).

> [tab] TUI
>
> ```bash theme={null}
> npx @modelcontextprotocol/inspector --tui node path/to/server/index.js
> ```
>
> See [TUI client](/docs/2026-07-28/tools/inspector/tui).

### Inspecting published servers

Pass the command that launches the server as the Inspector's arguments, or point it at a remote server with `--server-url`:

> [tab] npm package
>
> ```bash theme={null}
> npx -y @modelcontextprotocol/inspector npx @modelcontextprotocol/server-filesystem ~/Desktop
> ```

> [tab] PyPI package
>
> ```bash theme={null}
> npx @modelcontextprotocol/inspector uvx mcp-server-git --repository ~/code/mcp/servers.git
> ```

> [tab] Remote HTTP server
>
> ```bash theme={null}
> npx @modelcontextprotocol/inspector --server-url https://api.example.com/mcp --transport http
> ```

Always read a server's own README first, since every server requires different commands and arguments.

> [!WARNING]
>
> **The Inspector stores secrets (OAuth tokens, OAuth client secrets, and stdio
> `env:` values) in the OS keychain when one is available.** On a machine with
> no keychain (Linux without libsecret or a Secret Service, headless and SSH
> sessions, Termux, and containers with a mounted volume) they are saved to
> `~/.mcp-inspector/secrets.json` instead, **unencrypted unless you supply a
> key**. See [Where secrets are
> stored](/docs/2026-07-28/tools/inspector/configuration#where-secrets-are-stored)
> for how to get a keychain back, encrypt the file, or keep secrets in memory
> only.

## Launcher flags vs. client flags

`mcp-inspector`, the binary that `npx @modelcontextprotocol/inspector` runs, is a thin launcher. It owns only two things:

1. **The mode flag:** `--web` (default), `--cli`, or `--tui`. At most one; passing two errors with `Specify at most one of --web, --cli, or --tui.`
2. **`-h` / `--help`.**

Everything else (`--catalog`, `--config`, `--server-url`, `--transport`, `--method`, the OAuth flags) is defined by the *client*, not the launcher, and the clients do not all define the same set. The [Configuration and flags](/docs/2026-07-28/tools/inspector/configuration) page is organized that way, by owner.

> [!NOTE]
>
> Mode flags are recognized only at the front of the command line: the first token that isn't `--web` / `--cli` / `--tui` ends launcher parsing, and everything after it is forwarded to the client unchanged. That's what lets a literal `--cli` appear later as one of your server's own arguments:
>
> ```bash theme={null}
> mcp-inspector --cli node server.js --cli   # mode is CLI; the trailing --cli goes to server.js
> ```

> [!NOTE]
>
> `--help` behaves differently with and without a mode flag. Without one,
> `-h`/`--help` anywhere on the command line (even after a server command)
> prints the launcher's help and exits. With a mode flag it is forwarded, so
> `mcp-inspector --cli --help` prints the CLI's full flag reference instead.

## Where to go next

> [card] [Web client](/docs/2026-07-28/tools/inspector/web)
>
> A tab-by-tab walkthrough of the graphical inspector.

> [card] [CLI client](/docs/2026-07-28/tools/inspector/cli)
>
> Method reference, output formats, exit codes, and CI recipes.

> [card] [TUI client](/docs/2026-07-28/tools/inspector/tui)
>
> Terminal navigation and keyboard reference.

> [card] [Configuration and flags](/docs/2026-07-28/tools/inspector/configuration)
>
> Catalog vs. config files, the full per-client flag reference, and
> environment variables.

> [card] [Authorization](/docs/2026-07-28/tools/inspector/authorization)
>
> The OAuth flow end to end, mid-session re-authorization, and loopback
> callbacks.

> [card] [Protocol eras](/docs/2026-07-28/tools/inspector/protocol-eras)
>
> Legacy vs. modern (2026-07-28) operation, and how every tab changes between
> protocol eras.

> [card] [mcpdo connection client](/docs/2026-07-28/tools/inspector/mcpdo)
>
> Connect once, then run many commands against a named connection.

> [card] [Load testing](/docs/2026-07-28/tools/inspector/load-testing)
>
> Concurrent and sustained load from the web client, the CLI, or mcpdo, with
> CI thresholds and baselines.

> [card] [Security](/docs/2026-07-28/tools/inspector/security)
>
> The threat model: the web backend's token, Docker, secret storage, stdio
> servers, and the mcpdo daemon.

> [card] [Recipes](/docs/2026-07-28/tools/inspector/recipes)
>
> Importing client configs, reviewing MCP Apps, Docker, and network hosting.

> [card] [Debugging guide](/docs/2026-07-28/tools/debugging)
>
> Broader debugging strategies beyond the Inspector.